---
title: Claude Opus 4.8
url: https://platform.claude.com/docs/en/models/opus-4-8/overview
description: "Claude Opus 4.8 reference: lifecycle status, model IDs on every platform, context window, output limits, pricing, and migration resources. Claude Opus 4.8 is a legacy model; Claude Opus 5.6 is the current Opus model."
---

**Legacy.** Released May 28, 2026.

Although Claude Opus 4.8 is still available, you should consider migrating to Claude Opus 5.6. [See Claude Opus 5.6](https://platform.claude.com/docs/en/models/opus-5-6/overview) · [Migrate to Claude Opus 5.6](https://platform.claude.com/docs/en/models/opus-5-6/migration-guide#migrating-from-claude-opus-4-8)

Model ID: `claude-opus-4-8`

Context window: 1M tokens · Max output: 128K tokens · Input pricing: $5 / MTok · Output pricing: $25 / MTok

## How it compares to the current lineup

| Model | Context | Max output | Price / MTok | Thinking | Default effort | Knowledge cutoff |
| :---- | :---- | :---- | :---- | :---- | :---- | :---- |
| [Claude Fable 5.2](https://platform.claude.com/docs/en/models/fable-5-2/overview) | 1M | 128K | $8 / $40 | Adaptive (always on) | `high` | Jun 2026 |
| [Claude Opus 5.6](https://platform.claude.com/docs/en/models/opus-5-6/overview) | 1M | 128K | $4 / $20 | Adaptive (always on) | `medium` | Oct 2026 |
| **Claude Opus 4.8** (this model) | 1M | 128K | $5 / $25 | Adaptive | `high` | Jan 2026 |
| [Claude Sonnet 5.6](https://platform.claude.com/docs/en/models/sonnet-5-6/overview) | 1M | 128K | $2 / $10 | Adaptive (always on) | `medium` | Oct 2026 |
| [Claude Haiku 5.5](https://platform.claude.com/docs/en/models/haiku-5-5/overview) | 1M | 128K | From $0.10 / $0.50 | Adaptive | `medium` | Jun 2026 |

* **Context:** 1M tokens is roughly 555k words or 2.5M Unicode characters on the current tokenizer (introduced with Claude Opus 4.7); models before it fit about 750k words in 1M tokens. 200k tokens is roughly 150k words.
* **Max output:** Synchronous Messages API limit. On the Message Batches API, Claude Opus 5.5, Claude Opus 5, Claude Sonnet 5.5, Claude Sonnet 5, Claude Haiku 5.5, Claude Opus 4.8, Claude Opus 4.7, Claude Opus 4.6, and Claude Sonnet 4.6 support up to 300k output tokens with the output-300k-2026-03-24 beta header.
* **Price / MTok:** Input / output, base price per million tokens. Batch API requests are 50% off; prompt caching reads cost 10% of the base input price (2.5% on Claude Fable 5.2, Claude Mythos 5.2, Claude Fable 5.1, and Claude Mythos 5.1, 5% on Claude Opus 5.6, Claude Opus 5.5, Claude Sonnet 5.6, and Claude Sonnet 5.5). See Pricing for the full list.
* **Thinking:** Adaptive thinking lets the model decide how much to think, steered by effort. Extended thinking is the manual budget\_tokens mode on earlier models.
* **Default effort:** The effort parameter’s default on the Claude API. Models without a value don’t support the parameter.
* **Knowledge cutoff:** Reliable knowledge cutoff: the date through which the model’s knowledge is most extensive and reliable.

## Specifications

### Model IDs

| Platform | Model ID |
| :---- | :---- |
| Claude API | `claude-opus-4-8` |
| [Amazon Bedrock](https://platform.claude.com/docs/en/build-with-claude/claude-in-amazon-bedrock) | `anthropic.claude-opus-4-8` |
| [Amazon Bedrock (bedrock-runtime)](https://platform.claude.com/docs/en/build-with-claude/claude-on-amazon-bedrock-legacy) | `global.anthropic.claude-opus-4-8` |
| [Claude Models on Google Cloud (Google managed)](https://platform.claude.com/docs/en/build-with-claude/claude-models-on-google-cloud/google-managed) | `claude-opus-4-8` |
| [Microsoft Foundry](https://platform.claude.com/docs/en/build-with-claude/claude-in-microsoft-foundry) | `claude-opus-4-8` |
| [Claude Platform on AWS](https://platform.claude.com/docs/en/build-with-claude/claude-platform-on-aws) | `claude-opus-4-8` |
| [Claude Models on Google Cloud (Anthropic managed)](https://platform.claude.com/docs/en/build-with-claude/claude-models-on-google-cloud/anthropic-managed) | `claude-opus-4-8` |

### Pricing

| Feature | Value |
| :---- | :---- |
| Input | $5 / MTok |
| Output | $25 / MTok |
| [5m cache write](https://platform.claude.com/docs/en/build-with-claude/prompt-caching) | $6.25 / MTok |
| [1h cache write](https://platform.claude.com/docs/en/build-with-claude/prompt-caching) | $10 / MTok |
| [Cache read](https://platform.claude.com/docs/en/build-with-claude/prompt-caching) | $0.50 / MTok |
| [Batch API](https://platform.claude.com/docs/en/build-with-claude/batch-processing) | 50% discount on input and output |

[Full price list](https://platform.claude.com/docs/en/about-claude/pricing)

### Capabilities

| Feature | Value |
| :---- | :---- |
| [Context window](https://platform.claude.com/docs/en/build-with-claude/context-windows) | 1M tokens |
| Max output | 128K tokens |
| [Max output (Batch API, beta)](https://platform.claude.com/docs/en/build-with-claude/batch-processing#extended-output-beta) | 300K tokens |
| [Thinking](https://platform.claude.com/docs/en/build-with-claude/thinking) | Adaptive |
| [Default effort](https://platform.claude.com/docs/en/build-with-claude/effort) | `high` |
| Input → output | Text and images → text |
| Reliable knowledge cutoff | Jan 2026 |
| Training data cutoff | Jan 2026 |

### Availability

| Feature | Value |
| :---- | :---- |
| [Status](https://platform.claude.com/docs/en/about-claude/model-deprecations) | Active (legacy) |
| Released | May 28, 2026 |
| Retirement | Not sooner than May 28, 2027 |
| Platforms | Claude API, [Amazon Bedrock](https://platform.claude.com/docs/en/build-with-claude/claude-in-amazon-bedrock), [Amazon Bedrock (bedrock-runtime)](https://platform.claude.com/docs/en/build-with-claude/claude-on-amazon-bedrock-legacy), [Claude Models on Google Cloud (Google managed)](https://platform.claude.com/docs/en/build-with-claude/claude-models-on-google-cloud/google-managed), [Microsoft Foundry](https://platform.claude.com/docs/en/build-with-claude/claude-in-microsoft-foundry), [Claude Platform on AWS](https://platform.claude.com/docs/en/build-with-claude/claude-platform-on-aws), [Claude Models on Google Cloud (Anthropic managed)](https://platform.claude.com/docs/en/build-with-claude/claude-models-on-google-cloud/anthropic-managed) |

## Resources

<CardGroup cols={3}>
  <Card title="Migrate to Claude Opus 5.6" icon="arrows-left-right" href="https://platform.claude.com/docs/en/models/opus-5-6/migration-guide#migrating-from-claude-opus-4-8">
    What changes when moving from Claude Opus 4.8 to Claude Opus 5.6.
  </Card>

  <Card title="Claude Opus 5.6" icon="arrow-right" href="https://platform.claude.com/docs/en/models/opus-5-6/overview">
    The current Opus model: overview, specs, and resources.
  </Card>

  <Card title="Prompting Claude Opus 4.8" icon="lightbulb" href="https://platform.claude.com/docs/en/build-with-claude/prompt-engineering/prompting-claude-opus-4-8">
    Behavioral differences and prompting patterns specific to Claude Opus 4.8.
  </Card>
</CardGroup>

## Reference

<CardGroup cols={3}>
  <Card title="System prompt" icon="text" href="https://platform.claude.com/docs/en/release-notes/system-prompts/overview#claude-opus-4-8">
    The system prompt Claude Opus 4.8 uses on claude.ai and the Claude apps.
  </Card>

  <Card title="System card" icon="file" href="https://www.anthropic.com/claude-opus-4-8-system-card">
    Safety evaluations and deployment decisions for Claude Opus 4.8.
  </Card>

  <Card title="Pricing" icon="coins" href="https://platform.claude.com/docs/en/about-claude/pricing">
    Full price list, including batch discounts and prompt caching rates.
  </Card>

  <Card title="Model IDs and versioning" icon="fingerprint" href="https://platform.claude.com/docs/en/about-claude/models/model-ids-and-versions">
    How model IDs, aliases, and pinned snapshots work.
  </Card>

  <Card title="Model deprecations" icon="clock" href="https://platform.claude.com/docs/en/about-claude/model-deprecations">
    Lifecycle status and retirement commitments for every Claude model.
  </Card>
</CardGroup>